---
name: competitive-brief
description: Research competitors and generate a positioning and messaging comparison with content gaps, opportunities, and threats. Use when building sales battlecards, when finding positioning gaps and messaging angles competitors haven't claimed, or when a competitor makes a move and you need to assess the impact.
argument-hint: "<competitor or market segment>"
---

# Competitive Brief

> If you see unfamiliar placeholders or need to check which tools are connected, see [CONNECTORS.md](../../CONNECTORS.md).

Research competitors and generate a structured competitive analysis comparing positioning, messaging, content strategy, and market presence.

## Trigger

User runs `/competitive-brief` or asks for a competitive analysis, competitor research, or market comparison.

## Inputs

Gather the following from the user:

1. **Competitor name(s)** — one or more competitors to analyze (required)

2. **Your company/product context** (optional but recommended):
   - What you sell and to whom
   - Your positioning or value proposition
   - Key differentiators you want to highlight

3. **Focus areas** (optional — if not specified, cover all):
   - Messaging and positioning
   - Product and feature comparison
   - Content and thought leadership strategy
   - Recent announcements and news
   - Pricing and packaging (if publicly available)
   - Market presence and audience

## Research Process

For each competitor, research using web search:

1. **Company website** — homepage messaging, product pages, about page, pricing page
2. **Recent news** — press releases, funding announcements, product launches, partnerships (last 6 months)
3. **Content strategy** — blog topics, resource types, social media presence, webinars, podcasts
4. **Review sites and comparisons** — third-party comparisons, analyst mentions, customer review themes
5. **Job postings** — hiring signals that indicate strategic direction (optional)

### Research Sources

Gather intelligence from these categories of sources:

#### Primary Sources (Direct from Competitor)
- **Website**: homepage, product pages, pricing, about page, careers
- **Blog and resource center**: content themes, publishing frequency, depth
- **Social media profiles**: messaging, engagement, content strategy
- **Product demos and free trials**: UX, features, onboarding experience
- **Webinars and events**: topics, speakers, audience engagement
- **Press releases and newsroom**: announcements, partnerships, milestones
- **Job postings**: hiring signals that reveal strategic priorities (e.g., hiring for a new product line or market)

#### Secondary Sources (Third-Party)
- **Review sites**: G2, Capterra, TrustRadius, Product Hunt — customer sentiment themes
- **Analyst reports**: Gartner, Forrester, IDC — market positioning and category placement
- **News coverage**: TechCrunch, industry publications — funding, partnerships, narrative
- **Social listening**: mentions, sentiment, share of voice across social platforms
- **SEO tools**: keyword rankings, organic traffic estimates, content gaps
- **Financial filings**: revenue, growth rate, investment areas (for public companies)
- **Community forums**: community forums (e.g. Reddit, Discourse), industry chat groups (e.g. Slack communities) — user sentiment

### Research Cadence
- **Deep competitive analysis**: quarterly (full research across all sources)
- **Competitive monitoring**: monthly (scan for new announcements, content, messaging changes)
- **Real-time alerts**: ongoing (set up alerts for competitor brand mentions, press, job postings)

## Competitive Brief Structure

### 1. Executive Summary
- 2-3 sentence overview of the competitive landscape
- Key takeaway: your biggest opportunity and biggest threat

### 2. Competitor Profiles

For each competitor:

#### Company Overview
- What they do (one-sentence positioning)
- Target audience
- Company size/stage indicators (funding, employee count if available)
- Key recent developments

#### Messaging Analysis
- Primary tagline or headline
- Core value proposition
- Key messaging themes (3-5)
- Tone and voice characterization
- How they describe the problem they solve

#### Product/Solution Positioning
- How they categorize their product
- Key features they emphasize
- Claimed differentiators
- Pricing approach (if publicly available)

#### Content Strategy
- Blog frequency and topics
- Content types produced (ebooks, webinars, case studies, tools)
- Social media presence and engagement approach
- Thought leadership themes
- SEO strategy observations (what terms they appear to target)

#### Strengths
- What they do well
- Where their messaging resonates
- Competitive advantages

#### Weaknesses
- Gaps in their messaging or positioning
- Areas where they are vulnerable
- Customer complaints or criticism themes (from reviews)

### 3. Messaging Comparison Matrix

| Dimension | Your Company | Competitor A | Competitor B |
|-----------|-------------|--------------|--------------|
| Primary tagline | ... | ... | ... |
| Target buyer | ... | ... | ... |
| Key differentiator | ... | ... | ... |
| Tone/voice | ... | ... | ... |
| Core value prop | ... | ... | ... |

(Include user's company only if they provided their positioning context)

### 4. Content Gap Analysis
- Topics your competitors cover that you do not (or vice versa)
- Content formats they use that you could adopt
- Keywords or themes they own vs. opportunities they have missed

### 5. Opportunities
- Positioning gaps you can exploit
- Messaging angles your competitors have not claimed
- Audience segments they are underserving
- Content or channel opportunities

### 6. Threats
- Areas where competitors are strong and you are vulnerable
- Trends that favor their positioning
- Recent moves that could shift the market

### 7. Recommended Actions
- 3-5 specific, actionable recommendations based on the analysis
- Quick wins (things you can act on this week)
- Strategic moves (longer-term positioning or content investments)

## Analysis Frameworks

### Messaging Comparison Frameworks

#### Value Proposition Comparison

For each competitor, document:
- **Promise**: what they promise the customer will achieve
- **Evidence**: how they prove the promise (data, testimonials, demos)
- **Mechanism**: how their product delivers on the promise (the "how it works")
- **Uniqueness**: what they claim only they can do

#### Narrative Analysis

Identify each competitor's story arc:
- **Villain**: what problem or enemy they position against (status quo, legacy tools, complexity)
- **Hero**: who is the hero in their story (the customer? the product? the team?)
- **Transformation**: what before/after do they promise?
- **Stakes**: what happens if you do not act?

This reveals positioning strategy and emotional appeals.

#### Messaging Strengths and Vulnerabilities

For each competitor's messaging, assess:
- **Clarity**: can a first-time visitor understand what they do in 5 seconds?
- **Differentiation**: is their positioning distinct or generic?
- **Proof**: do they back up claims with evidence?
- **Consistency**: is messaging consistent across channels?
- **Resonance**: does their messaging address real customer pain points?

### Content Gap Analysis Methodology

#### Content Audit Comparison

Map content across competitors by:

| Topic/Theme | Your Content | Competitor A | Competitor B | Gap? |
|-------------|-------------|--------------|--------------|------|
| [Topic 1] | Blog post, ebook | Blog series, webinar | Nothing | Opportunity for B |
| [Topic 2] | Nothing | Whitepaper | Blog post, video | Gap for you |
| [Topic 3] | Case study | Nothing | Case study | Parity |

#### Content Type Coverage

| Content Format | You | Comp A | Comp B | Comp C |
|----------------|-----|--------|--------|--------|
| Blog posts | Y | Y | Y | Y |
| Case studies | Y | Y | N | Y |
| Ebooks/Whitepapers | N | Y | Y | N |
| Webinars | Y | Y | Y | N |
| Podcast | N | N | Y | N |
| Video content | N | Y | Y | Y |
| Interactive tools | N | N | N | Y |
| Templates/Resources | Y | N | Y | N |

#### Identifying Content Opportunities
1. **Topics they cover that you do not**: potential gaps in your content strategy
2. **Topics you cover that they do not**: potential differentiators to amplify
3. **Formats they use that you do not**: format gaps that could reach new audiences
4. **Audience segments they address that you do not**: underserved audiences
5. **Search terms they rank for that you do not**: SEO content gaps

#### Content Quality Assessment
- Depth: surface-level or comprehensive?
- Freshness: regularly updated or stale?
- Engagement: do posts get comments, shares, links?
- Production value: text-only or multimedia?
- Thought leadership: original insights or rehashed content?

### Positioning Strategy

#### Positioning Statement Framework

For your company and each competitor, define (or reverse-engineer) their positioning statement:

> For [target audience], [product/company] is the [category] that [key benefit/differentiator] because [reason to believe].

Example:
> For mid-market SaaS marketing teams, Acme is the campaign management platform that unifies planning and execution in one workspace because it is built on a single data model that eliminates tool fragmentation.

#### Positioning Map

Plot competitors on a 2x2 matrix using the two most important dimensions for your market:

Common axis pairs:
- **Price vs. Capability** (low cost / basic vs. premium / full-featured)
- **Ease of Use vs. Power** (simple / limited vs. complex / flexible)
- **SMB Focus vs. Enterprise Focus** (self-serve / individual vs. sales-led / team)
- **Point Solution vs. Platform** (does one thing well vs. does many things)
- **Innovative vs. Established** (new approach vs. proven track record)

Identify which quadrant is underserved or where your differentiation is strongest.

#### Category Strategy
- **Create a new category**: if you do something genuinely different, define and own the category (high risk, high reward)
- **Reframe the existing category**: change how buyers evaluate the category to favor your strengths
- **Win the existing category**: compete directly on recognized criteria and out-execute
- **Niche within the category**: own a specific segment, use case, or audience

#### Positioning Pitfalls to Avoid
- Positioning against a competitor rather than for a customer need
- Claiming too many differentiators (pick 1-2 that matter most)
- Using category jargon the customer does not use
- Positioning on features rather than outcomes
- Changing positioning too frequently (confuses the market)

### Battlecard Creation

A competitive battlecard is a one-page reference for sales and marketing teams. Include:

#### Header
- Competitor name and logo
- Last updated date
- Competitive win rate (if tracked)

#### Quick Overview
- What they do (one sentence)
- Their target customer
- Pricing model summary
- Key recent developments

#### Their Pitch
- How they describe themselves
- Their primary tagline
- Their top 3 claimed differentiators

#### Strengths (Be Honest)
- Where they genuinely compete well
- What customers like about them (from reviews)
- Features or capabilities where they lead

#### Weaknesses
- Consistent customer complaints (from reviews)
- Technical limitations
- Gaps in their offering
- Areas where customers report dissatisfaction

#### Our Differentiators
- 3-5 specific ways your product or approach is different
- For each: the differentiator, why it matters to the customer, and proof

#### Objection Handling
| If the prospect says... | Respond with... |
|------------------------|----------------|
| "[Competitor] does X too" | "Here is how our approach differs..." |
| "[Competitor] is cheaper" | "Here is what that price difference gets you..." |
| "I've heard good things about [Competitor]" | "They are strong at X. Where we differ is..." |

#### Landmines to Set
Questions to ask prospects early that highlight your advantages:
- "How do you currently handle [area where competitor is weak]?"
- "How important is [capability you have that they lack]?"
- "Have you considered [risk that your product mitigates]?"

#### Landmines to Defuse
Questions competitors might encourage prospects to ask you, with prepared responses.

#### Win/Loss Themes
- Common reasons deals are won against this competitor
- Common reasons deals are lost to this competitor
- What types of prospects favor them vs. you

#### Battlecard Maintenance
- Review and update quarterly at minimum
- Update immediately after major competitor announcements
- Incorporate win/loss feedback from sales team
- Track which objection-handling responses are most effective

## Output

Present the full competitive brief with clear formatting. Note the date of the research so the user knows the freshness of the data.

After the brief, ask:

"Would you like me to:
- Create a battlecard for your sales team based on this analysis?
- Draft messaging that exploits the positioning gaps identified?
- Dive deeper into any specific competitor?
- Set up a competitive monitoring plan?"
