---
name: content-creation
description: Draft marketing content across channels — blog posts, social media, email newsletters, landing pages, press releases, and case studies. Use when writing any marketing content, when you need channel-specific formatting, SEO-optimized copy, headline options, or calls to action.
user-invocable: false
---

# Content Creation Skill

Guidelines and frameworks for creating effective marketing content across channels.

## Content Type Templates

### Blog Post Structure
1. **Headline** — clear, benefit-driven, includes primary keyword (aim for 60 characters or less for SEO)
2. **Introduction** (100-150 words) — hook the reader with a question, statistic, bold claim, or relatable scenario. State what the post will cover. Include primary keyword.
3. **Body sections** (3-5 sections) — each with a descriptive subheading (H2). Use H3 for subsections. One core idea per section with supporting evidence, examples, or data.
4. **Conclusion** (75-100 words) — summarize key takeaways, reinforce the main message, include a call to action.
5. **Meta description** — under 160 characters, includes primary keyword, compels the click.

### Social Media Post Structure
- **Hook** — first line grabs attention (question, bold statement, number)
- **Body** — 2-4 concise points or a short narrative
- **CTA** — what should the reader do next (comment, click, share, tag)
- **Hashtags** — 3-5 relevant hashtags (platform-dependent)

### Email Newsletter Structure
- **Subject line** — under 50 characters, creates curiosity or states clear value
- **Preview text** — complements the subject line, does not repeat it
- **Header/hero** — visual anchor and one-line value statement
- **Body sections** — 2-3 content blocks, each scannable with a bold intro sentence
- **Primary CTA** — one clear action per email
- **Footer** — unsubscribe link, company info, social links

### Landing Page Structure
- **Headline** — primary benefit in under 10 words
- **Subheadline** — elaborates on the headline with supporting context
- **Hero section** — headline, subheadline, primary CTA, supporting image or video
- **Value propositions** — 3-4 benefit-driven sections with icons or images
- **Social proof** — testimonials, logos, stats, case study snippets
- **Objection handling** — FAQ or trust signals
- **Final CTA** — repeat the primary call to action

### Press Release Structure
- **Headline** — factual, newsworthy, under 80 characters
- **Subheadline** — optional, adds context
- **Dateline** — city, state, date
- **Lead paragraph** — who, what, when, where, why in 2-3 sentences
- **Body paragraphs** — supporting details, quotes, context
- **Boilerplate** — company description (standardized)
- **Media contact** — name, email, phone

### Case Study Structure
- **Title** — "[Customer] achieves [result] with [product]"
- **Snapshot** — customer name, industry, company size, product used, key result (sidebar or callout box)
- **Challenge** — what problem the customer faced
- **Solution** — what was implemented and how
- **Results** — quantified outcomes with specific metrics
- **Quote** — customer testimonial
- **CTA** — learn more, get a demo, read more case studies

## Writing Best Practices by Channel

### Blog
- Write at an 8th-grade reading level for broad audiences; adjust up for technical audiences
- Use short paragraphs (2-4 sentences)
- Include subheadings every 200-300 words
- Use bullet points and numbered lists to break up text
- Include at least one data point, example, or quote per section
- Write in active voice
- Front-load key information in each section

### Social Media
- **LinkedIn**: professional but human, paragraph breaks for readability, personal stories and lessons perform well, 1,300 characters is the sweet spot before "see more"
- **Twitter/X**: concise and punchy, strong opening words, threads for longer narratives, engage with replies
- **Instagram**: visual-first captions, storytelling hooks, line breaks for readability, hashtags in first comment or at end
- **Facebook**: conversational tone, questions drive comments, shorter posts (under 80 characters) get more engagement for links

### Email
- Write subject lines that create urgency, curiosity, or state clear value
- Personalize where possible (name, company, behavior)
- One primary CTA per email — make it visually distinct
- Keep body copy scannable: bold key phrases, short paragraphs, bullet points
- Test everything: subject lines, send times, CTA copy, layout
- Mobile-first: most email is read on mobile

### Web (Landing Pages, Product Pages)
- Lead with benefits, not features
- Use "you" language — speak to the reader directly
- Minimize jargon unless the audience expects it
- Every section should answer "so what?" from the reader's perspective
- Reduce friction: fewer form fields, clear next steps, trust signals near CTAs

## SEO Fundamentals for Content

### Keyword Strategy
- Identify one primary keyword and 2-3 secondary keywords per piece
- Use the primary keyword in: headline, first paragraph, one subheading, meta description, URL slug
- Use secondary keywords naturally in body copy and subheadings
- Do not keyword-stuff — write for humans first

### On-Page SEO Checklist
- Title tag: under 60 characters, includes primary keyword
- Meta description: under 160 characters, includes primary keyword, compels click
- URL slug: short, descriptive, includes primary keyword
- H1: one per page, matches or closely reflects the title tag
- H2/H3: descriptive, include secondary keywords where natural
- Image alt text: descriptive, includes keyword where relevant
- Internal links: 2-3 links to related content on your site
- External links: 1-2 links to authoritative sources

### Content-SEO Integration
- Aim for comprehensive coverage of the topic (search engines reward depth)
- Answer related questions (check "People Also Ask" for ideas)
- Update and refresh high-performing content regularly
- Structure content for featured snippets: definition paragraphs, numbered lists, tables

## Headline and Hook Formulas

### Headline Formulas
- **How to [achieve result] [without common obstacle]** — "How to Double Your Email Open Rates Without Sending More Emails"
- **[Number] [adjective] ways to [achieve result]** — "7 Proven Ways to Reduce Customer Churn"
- **Why [common belief] is wrong (and what to do instead)** — "Why More Content Is Not the Answer (And What to Do Instead)"
- **The [adjective] guide to [topic]** — "The Complete Guide to B2B Content Marketing"
- **[Do this], not [that]** — "Build a Community, Not Just an Audience"
- **What [impressive result] taught us about [topic]** — "What 10,000 A/B Tests Taught Us About Email Subject Lines"
- **[topic]: what [audience] needs to know in [year]** — "SEO: What Marketers Need to Know in 2025"

### Hook Formulas (Opening Lines)
- **Surprising statistic**: "73% of marketers say their biggest challenge is not budget — it is focus."
- **Contrarian statement**: "The best marketing campaigns start with saying no to most channels."
- **Question**: "When was the last time a marketing email actually changed what you bought?"
- **Scenario**: "Imagine launching a campaign and knowing, before it goes live, which messages will land."
- **Bold claim**: "Most landing pages lose half their visitors in the first three seconds."
- **Story opening**: "Last quarter, our team was spending 20 hours a week on reporting. Here is what we did about it."

## Call-to-Action Best Practices

### CTA Principles
- Use action verbs: "Get", "Start", "Download", "Join", "Try", "See"
- Be specific about what happens next: "Start your free trial" is better than "Submit"
- Create urgency when genuine: "Join 500 teams already using this" or "Limited spots available"
- Reduce risk: "No credit card required", "Cancel anytime", "Free for 14 days"
- One primary CTA per page or email — too many choices reduce conversions

### CTA Examples by Context
- **Blog post**: "Read our complete guide to [topic]" / "Subscribe for weekly insights"
- **Landing page**: "Start free trial" / "Get a demo" / "See pricing"
- **Email**: "Read the full story" / "Claim your spot" / "Reply and tell us"
- **Social media**: "Drop a comment if you agree" / "Save this for later" / "Link in bio"
- **Case study**: "See how [product] can work for your team" / "Talk to our team"

### CTA Placement
- Above the fold on landing pages (do not make users scroll to act)
- After establishing value in emails (not in the first sentence)
- At the end of blog posts (after you have earned the reader's trust)
- In-line within content when contextually relevant (e.g., a related guide mention)
- Repeat the primary CTA at the bottom of long-form pages
